# Connectors

## How tool references work

Plugin files use `~~category` as a placeholder for whatever tool the user connects in that category. For example, `~~data warehouse` might mean Snowflake, BigQuery, or any other warehouse with an MCP server.

Plugins are **tool-agnostic** — they describe workflows in terms of categories (data warehouse, notebook, product analytics, etc.) rather than specific products. The `.mcp.json` pre-configures specific MCP servers, but any MCP server in that category works.

## Connectors for this plugin

| Category | Placeholder | Included servers | Other options |
|----------|-------------|-----------------|---------------|
| Data warehouse | `~~data warehouse` | Snowflake\*, Databricks\*, BigQuery, Definite\* | Redshift, PostgreSQL, MySQL |
| Notebook | `~~notebook` | Hex | Jupyter, Deepnote, Observable |
| Product analytics | `~~product analytics` | Amplitude | Mixpanel, Heap |
| Project tracker | `~~project tracker` | Atlassian (Jira/Confluence) | Linear, Asana |

\* Placeholder — MCP URL not yet configured
