# Data Analyst Plugin

A data analyst plugin primarily designed for [Cowork](https://claude.com/product/cowork), Anthropic's agentic desktop application — though it also works in Claude Code. SQL queries, data exploration, visualization, dashboards, and insight generation. Works with any data warehouse, any SQL dialect, and any analytics stack.

## Installation

```
claude plugin marketplace add anthropics/knowledge-work-plugins
claude plugin install data@knowledge-work-plugins
```

## What It Does

This plugin transforms Claude into a data analyst collaborator. It helps you explore datasets, write optimized SQL, build visualizations, create interactive dashboards, and validate analyses before sharing with stakeholders.

### With a Data Warehouse Connection

Connect your data warehouse MCP server (e.g., Snowflake, Databricks, BigQuery, or any SQL-compatible database) for the best experience. Claude will:

- Query your data warehouse directly
- Explore schemas and table metadata
- Run analyses end-to-end without copy-pasting
- Iterate on queries based on results

### Without a Data Warehouse Connection

Without a data warehouse connection, paste SQL results or upload CSV/Excel files for analysis and visualization. Claude can also write SQL queries for you to run manually, and then analyze the results you provide.

## Commands

| Command | Description |
|---------|-------------|
| `/analyze` | Answer data questions -- from quick lookups to full analyses |
| `/explore-data` | Profile and explore a dataset to understand its shape, quality, and patterns |
| `/write-query` | Write optimized SQL for your dialect with best practices |
| `/create-viz` | Create publication-quality visualizations with Python |
| `/build-dashboard` | Build interactive HTML dashboards with filters and charts |
| `/validate` | QA an analysis before sharing -- methodology, accuracy, and bias checks |

## Skills

| Skill | Description |
|-------|-------------|
| `sql-queries` | SQL best practices across dialects, common patterns, and performance optimization |
| `data-exploration` | Data profiling, quality assessment, and pattern discovery |
| `data-visualization` | Chart selection, Python viz code patterns, and design principles |
| `statistical-analysis` | Descriptive stats, trend analysis, outlier detection, and hypothesis testing |
| `data-validation` | Pre-delivery QA, sanity checks, and documentation standards |
| `interactive-dashboard-builder` | HTML/JS dashboard construction with Chart.js, filters, and styling |

## Example Workflows

### Ad-Hoc Analysis

```
You: /analyze What was our monthly revenue trend for the past 12 months, broken down by product line?

Claude: [Writes SQL query] → [Executes against data warehouse] → [Generates trend chart]
       → [Identifies key patterns: "Product line A grew 23% YoY while B was flat"]
       → [Validates results with sanity checks]
```

### Data Exploration

```
You: /explore-data users table

Claude: [Profiles table: 2.3M rows, 47 columns]
       → [Reports: created_at has 0.2% nulls, email has 99.8% cardinality]
       → [Flags: status column has unexpected value "UNKNOWN" in 340 rows]
       → [Suggests: "High-value dimensions to explore: plan_type, signup_source, country"]
```

### Query Writing

```
You: /write-query I need a cohort retention analysis -- users grouped by signup month,
     showing what % are still active 1, 3, 6, and 12 months later. We use Snowflake.

Claude: [Writes optimized Snowflake SQL with CTEs]
       → [Adds comments explaining each step]
       → [Includes performance notes about partition pruning]
```

### Dashboard Building

```
You: /build-dashboard Create a sales dashboard with monthly revenue, top products,
     and regional breakdown. Here's the data: [pastes CSV]

Claude: [Generates self-contained HTML file]
       → [Includes interactive Chart.js visualizations]
       → [Adds dropdown filters for region and time period]
       → [Opens in browser for review]
```

### Pre-Share Validation

```
You: /validate [shares analysis document]

Claude: [Reviews methodology] → [Checks for survivorship bias in churn analysis]
       → [Verifies aggregation logic] → [Flags: "Denominator excludes trial users
          which could overstate conversion rate by ~5pp"]
       → [Confidence: "Ready to share with noted caveat"]
```

## Connecting Your Data Stack

> If you see unfamiliar placeholders or need to check which tools are connected, see [CONNECTORS.md](CONNECTORS.md).

This plugin works best when connected to your data infrastructure. Add MCP servers for:

- **Data Warehouse**: Snowflake, Databricks, BigQuery, Definite, or any SQL-compatible database
- **Analytics/BI**: Amplitude, Looker, Tableau, or similar
- **Notebooks**: Jupyter, Hex, or similar
- **Spreadsheets**: Google Sheets, Excel
- **Data Orchestration**: Airflow, dbt, Dagster, Prefect
- **Data Ingestion**: Fivetran, Airbyte, Stitch

Configure MCP servers in your `.mcp.json` or Claude Code settings to enable direct data access.
